Claude on AWS

Give your team a thinking partner, build agents, and ship AI products to customers in your AWS environment.

Choose how to get started
Prev
0/5
Next

Deploy Claude in the 
environment you trust

Safety built in

Anthropic's frontier models focused on safety, paired with your AWS account, billing, and procurement controls.

Capabilities for your best work

Claude reads long documents, follows complex instructions, writes and refactors code, and works through problems.

Production infrastructure

Run with confidence on AWS scale and uptime, built for enterprise workloads.

Claude API

Claude Platform on AWS

Access the full Claude Platform on AWS with AWS-native authentication and billing, and dual commitment retirement.

Get started
Get API docs

Native Claude Experience

Native Claude experience and full suite of Claude models and capabilities on AWS.

Native AWS integration

Seamless integration with AWS for IAM and auditing.

One AWS invoice

Billed by AWS and counts against your AWS commitment.

“Using Claude Platform on AWS gives OpenRouter and our users direct access to the latest and greatest features of the native Claude API; everything our cutting edge customers and use cases need is available and we control access through the same AWS IAM credentials we use for other AWS services. It has delivered consistent performance on uptime, latency, and throughput, and working directly with the Anthropic team has helped us move faster.”

Tomas Oliva, AI Platform Engineer

“Claude Platform on AWS helped simplify how we access Claude, improved the experience for key users like our Claude Code engineers, and gave us a practical path to integrate further frontier AI capabilities into our cybersecurity and engineering workflows, while staying within our existing cloud operating model. The Anthropic team was engaged, collaborative, and gave us confidence as we expanded usage.”

Jonathan Echavarria, Principal Research Scientist

“Claude Platform on AWS gives us the canonical Anthropic API with AWS as the access layer, so we get full feature parity and day-one access to new model capabilities. Support has been one of the best parts, and it felt like one team across both companies, not two separate relationships. That kind of collaboration during scale-up is rare, and it's a big reason we've been able to keep moving as fast as we have.”

Avinash Vishwakarma, Chief Architect
Claude API

Claude on Amazon Bedrock

Use Claude models, fully managed by AWS. Build with unified governance and international data locality.

Get started
Get API docs

AWS security boundary

Inputs, outputs, and inference run inside the AWS security boundary you control supporting international data locality.

Unified governance

Apply your policies, logging, and access controls.

Familiar Bedrock SDK

Call Claude through the Bedrock SDK and integrate into your team’s AWS workflows.

“We use Claude Code in Amazon Bedrock for so many things. It’s incredible. I’ve been coding for a very long time, and Claude Code is career-changing for me.”

Jay Gowdy, Senior Principal Architect

“Legal use cases also require high-quality technical analysis, long context windows for processing detailed documents, and fast outputs. That’s why we’ve chosen Claude on Amazon Bedrock as an important part of our AI strategy.”

Jeff Reihl, Executive VP and CTO

“By extracting geospatial data from our vast content libraries, Claude rapidly builds personalized travel itineraries that would otherwise take our team days to craft manually. This has reduced our production costs already by 80% in tested markets.”

Chris Whyde, Senior VP of Engineering and Data Science
Prev
0/5
Next
Claude Apps

Claude Enterprise in AWS Marketplace

Secure products for employees, everywhere your teams work. Billed through AWS Marketplace.

Get started
Play video

Delegate tasks to Claude Cowork

Claude does research, builds polished, on-brand deliverables, and shows its work. You review, edit, and decide what ships.

Explore Claude Cowork
Play video

Take on more engineering work

Claude Code helps engineers move faster on the work they already do, in any IDE or terminal. It supports refactors, debugging, test coverage, and legacy code.

Explore Claude Code
Play video

Give everyone a thinking partner

Open Claude, ask a question, and work through the answer together.

Learn more

Bring Claude into your AWS environment

Claude Platform on AWS

Access the complete Claude Platform on AWS.

Claude Platform on AWS (API)

Claude on Amazon Bedrock

Frontier models inside the AWS security boundary.

Amazon Bedrock (API)

Claude Enterprise in
AWS Marketplace

A feature-rich way to put Claude in every employee's hands, billed through AWS.

AWS Marketplace (Apps)