Claude on Google Cloud

Build advanced AI agents with Claude on Google Cloud.

Get started
Read API docs

Built for performance, safety, and scale

Claude on Google Cloud lets you run Anthropic models with the infrastructure, governance, and scaling your team needs to go from prototype to production faster.

Optimize performance and efficiency

Control costs and maximize reliability with dedicated capacity and prompt caching so your production workloads run fast and stay predictable.

Safety at every layer

Claude on Google Cloud combines Anthropic's safety-focused models with Google Cloud's infrastructure, unified governance, and security  controls.

Simple to deploy, made to scale

Get started with Claude on Google Cloud immediately on serverless infrastructure that scales with your workload and provides exceptional performance. 

Build intelligent agents

Deploy powerful agents in production using Claude's frontier performance, MCP support, and Google Cloud’s comprehensive platform

Use cases

AI agents

Claude is built for agentic workflows, combining strong reasoning with the conversational quality needed for seamless human-agent collaboration.

Learn more

Coding

Claude handles complex engineering tasks that would take hours or days through top-tier performance on code, math, and reasoning.

Learn more

Customer support

Handle ticket triage, complex inquiries, and multi-step support workflows with the context and conversational tone customers expect.

Learn more

Financial analysis

Take teams from entry-level analysis to advanced predictive modeling, moving beyond manual processes to intelligent risk management.

Learn more
Building winning AI with Claude on Google Cloud

See how teams start, scale, and succeed with Claude on Google Cloud.

Read guide
Prev
Next
Ready to build with Claude on Google Cloud?

Lorem ipsum dolor sit amet, consectetur adipiscing elit suspendisse varius.

Get started

Training and resources

Complimentary certification course

Learn to deploy Claude on Google Cloud from setup to production. Build agents, implement tool use, and set up RAG. Earn a certificate upon completion.

Start learning

Hands-on tutorial

See how to connect Claude to BigQuery through Cloud API Registry. Build an agent that discovers datasets, reads schemas, and runs SQL queries using natural language.

View tutorial

Webinars and events

Explore our webinar library for on-demand sessions and upcoming events from Anthropic and Google Cloud experts.

Explore webinars

Proven results across industries

“The combination of Claude and Vertex AI helps us empower millions of merchants with our AI-enabled commerce assistant, Sidekick. There’s been a lot of merchants that we’ve talked to that say Sidekick ‘feels like a lifeline for small businesses’ and helps them ‘come out on top.”

Andrew McNamara, Director of Applied AI

“Our AI agent is made more powerful through Anthropic's Claude models running on Vertex AI. This integration allows us to easily connect with other Google Cloud services, like Cloud Run, to work together behind the scenes to help customers turn their ideas into apps.”

Amjad Masad, Founder and CEO

“With Claude running on Vertex AI, we saw a 20% to 30% increase in code development velocity… Running Claude on Google Cloud’s Vertex AI not only accelerates development projects, it enables us to hardwire security into code before it ships.”

Gunjan Patel, Director of Engineering, Office of the CPO

“Getting a model as powerful as Anthropic's Claude on Vertex AI is a win-win that makes life so much easier. We get a model that excels at tool calling on a comprehensive platform that integrates with our core Google Cloud workloads like GKE and Cloud Run — that's the magic.”

Justin Watts, Distinguished Engineer
Prev
0/5
Next