Claude in Microsoft Foundry

Deploy frontier AI solutions safely and simply, using your existing Azure ecosystem.

Get started
Read API docs

Simplify your path to AI production and business impact

Claude is now generally available in Microsoft Foundry. Build production applications and enterprise agents with Claude using the Azure authentication, billing, and governance you already have. Usage appears on your Azure invoice and, for customers with a Microsoft Azure commitment, counts toward your MACC. New with general availability, inference can run on Azure infrastructure in a US data zone, operated by Anthropic.

Frontier intelligence

Build apps and enterprise agents powered by the world's leading models for coding, agents, and office tasks.

Familiar workflows

Deploy Claude through Azure tools and workflows you already use, with Python, TypeScript, and C# SDKs and more.

Unified procurement

Claude models in Microsoft Foundry are eligible for Microsoft Azure Consumption Commitment (MACC).

Consolidated billing

Claude usage appears on your Azure invoice alongside other services, simplifying expense management.

Use cases for Claude

Coding

Anthropic’s models are at the forefront of coding, math, and reasoning skills. Claude can complete complex engineering tasks to solve problems that would typically take a full day of engineering work.

Learn more

Customer support

Claude can handle ticket triage, on-demand complex inquiries using rich context awareness, and multi-step support workflows—all with conversational responses and a warm tone.

Learn more

Productivity

Claude can extract relevant information from business emails and documents, categorize and summarize survey responses, and wrangle reams of text with high speed and accuracy.

Financial analysis

Claude can handle everything from entry-level financial analysis to advanced predictive modeling, connecting insights across regulatory filings, market reports, and internal data. 

Learn more