Powered by Claude

A curated list of businesses that use Claude to build better, faster, and safer.

Build with Claude
Filter
Thank you! Your submission has been received!
Oops! Something went wrong while submitting the form.

Anything is the AI product engineer for the next wave of entrepreneurs. It is a conversational coding platform that turns plain English into real, production-ready apps, handling mobile, web, design, AI, backend, databases, auth, hosting, and payments.

Coding tools
Creative content
Artic Wolf logoArtic Wolf logo

The Arctic Wolf AI Security Assistant provides customers with self-guided access to deeper security insights within the Aurora Platform. It streamlines investigations and alert comprehension by delivering instant answers, contextual enrichment, and actionable summaries—combining the scale of the platform’s data lake with expertise from Arctic Wolf’s global SOCs.

Cybersecurity
Attention logoAttention logo

Attention is an AI-powered sales agent platform that automates post-call activities, scores conversations and opportunities, and enables intelligent search across customer interactions. The integrated AI agents handle CRM updates, provide revenue leaders with real-time sales visibility, and generate accurate enablement content and reports in minutes rather than days.

Business intelligence
Augment Code logoAugment Code logo

Augment Code provides AI-powered coding assistance and development tools that help developers write better code faster with intelligent suggestions and automation.

Coding tools
Base44 LogoBase44 logo

Base44 is a platform that enables organizations to rapidly build secure, AI-powered web applications while maintaining scalability, security, and control.

Coding tools

Blitzy is the first autonomous software development platform built for large, complex enterprise codebases. It ingests millions of lines of code, maps every dependency, then orchestrates thousands of specialized agents to plan, build, and validate production-ready code. Claude powers the core of this process, from relationally mapping entire codebases to writing, refining, and testing code before handing it back to engineers.

Coding tools

Bolt.new creates apps and websites through AI chat.

Coding tools
Bubble logoBubble logo

Bubble is an AI app development platform that combines the speed of AI with the control of visual development so that anyone can launch powerful, scalable web and mobile apps without code.

Coding tools
Builder.io logoBuilder.io logo

Builder.io is a visual development platform that transforms design into production-ready code using AI. It integrates with Figma, any Git provider, and your backend through MCP and native integrations. Leveraging Anthropic, it helps teams generate and edit UI components, accelerating how they build, iterate, and ship digital experiences.

Creative content

Ship trusted code at AI speed with the world’s first autonomous validation platform.

Coding tools

Clay is a GTM development environment that helps companies turn any growth idea into reality through AI-powered data enrichment and automated workflows.

Data and analytics
Communications
CodeRabbit logoCodeRabbit logo

CodeRabbit is an industry's leading AI code review platform that cuts review time and bugs in half. CodeRabbit delivers context-aware, automated code reviews that fix even difficult to identify bugs, and frees up developer time.

Coding tools

Cogent is the world’s first AI Taskforce for enterprise cybersecurity teams that fully automates the Vulnerability Management lifecycle.

Cybersecurity
Data and analytics

Cursor is an AI-powered code editor built by Anysphere that provides intelligent code completion, generation, and editing capabilities to accelerate software development.

Coding tools
Databricks logoDatabricks logo

Databricks provides a unified analytics platform for big data and machine learning, enabling organizations to process, analyze, and derive insights from large datasets.

Data and analytics
Day.ai logoDay.ai logo

Day.ai is an AI-native CRM that brings the voice of the customer into every decision. Its product combines a meeting assistant, CRM and knowledge base into a single unified solution.

Communications
Data and analytics
Business intelligence
Coding tools
Devin logoDevin logo

Devin is an autonomous AI software engineer that can write, run and test code - helping ambitious engineering teams crush their backlogs and build better software faster.

Coding tools
Dust logo

Dust is building AI assistants for work that help teams be more productive by automating workflows and providing intelligent insights across various business functions.

Business intelligence
Elastic Search logoElastic Search logo

Elastic is the Search AI company helping organizations turn unstructured data into real-time results through a unified platform for search, observability, and security built on Elasticsearch. More than half of the Fortune 500 rely on Elastic’s distributed, open, cloud-ready solutions to build smarter, AI-powered applications. Elastic Attack Discovery leverages Claude to analyze alerts in customer's environment and identify threats.

Cybersecurity
Data and analytics

Ellipsis is an AI software developer that reviews code, fixes bugs, tracks engineering productivity, and automates workflows. Installed in over 67,000 repositories, Ellipsis increases engineering velocity by an average of 20%.

Coding tools
Factory logoFactory logo

Factory is building AI-powered software development agents that automate coding tasks and help engineering teams ship products faster.

Coding tools

In the agentic era, infrastructure and spend change faster than teams can track. Finout makes FinOps work at that scale by turning complex, shared spend into reliable ownership, allocation, unit economics, and planning. With Finout's Claude integration, teams automatically ingest cost and usage data via Claude's Admin API, gaining visibility across models, tokens, service tiers, and workspaces—all alongside other cloud and SaaS spend in one unified view..

Data and analytics
Gamma logoGamma logo

Gamma is an AI design partner for creating presentations, websites, social media, and documents. Over 50 million users create 700,000 presentations and assets daily.

Communications
Business intelligence
Data and analytics

GC AI is a legal platform built on Claude, tailored for in-house legal teams. We use Claude to power contract analysis, redlining, and legal research workflows with domain-specific prompting, system-level context, and enterprise-grade guardrails delivering faster and more accurate legal outcomes.

Business intelligence

Genspark is the all-in-one AI workspace powering the future of work. AI Slides, AI Sheets, AI Docs, and more AI tools enable effortless "vibe working." Any office work can be done with a simple prompt now. The 3-day workweek is Genspark's vision.

Coding tools
Greptile logoGreptile logo

Greptile is an AI-powered code review and repository analysis tool that helps developers understand large codebases by providing intelligent code search and analysis.

Coding tools
Data and analytics
Hackerone logoHackerone logo

Hai is HackerOne’s coordinated team of AI agents built to eliminate vulnerabilities at scale. It analyzes findings, prioritizes validated risk, generates actionable guidance, and mobilizes fixes across workflows so enterprises shift from managing vulnerabilities to achieving risk reduction with confidence.

Cybersecurity
Harvey logoHarvey logo

Harvey is domain-specific AI for legal and professional services, streamlining workflows in contract analysis, due diligence, compliance, and litigation. Global law firms and Fortune 500 enterprises use Harvey to drive efficiency, value, and faster, smarter decision-making across their operations.

Communications
Business intelligence
Highlight AI logoHighlight AI logo

Highlight AI is a context-aware desktop assistant that automatically detects meetings and tasks, transcribes calls, and helps with writing and research.

Communications
Data and analytics
Hostinger logoHostinger logo

Hostinger is a world-leading web hosting provider dedicated to helping millions succeed online. They offer services including  AI-powered Hostinger Horizons, designed to make online presence creation fast, affordable, and accessible for individuals and businesses worldwide.

Creative content
Interop.io logoInterop.io logo

Interop.io provides enterprise integration platform and connectivity solutions, enabling seamless data flow and interoperability between different applications and systems.

Data and analytics
Invideo logoInvideo logo

InVideo is an AI-powered video creation platform that helps users create professional videos quickly with AI-driven editing, templates, and automated workflows.

Creative content
iVerify logoiVerify logo

iVerify leads in mobile EDR, offering robust protection against mobile threats like fileless malware, smishing, malicious apps, ransomware, and credential theft on both iOS and Android. Its security platform spans consumer, enterprise, and government sectors, securing all workplace devices with privacy-focused BYOD and enterprise-grade solutions.

Cybersecurity

JetBrains develops professional software development tools and IDEs, including IntelliJ IDEA, PyCharm, and other productivity tools for developers.

Coding tools
Julius AI logoJulius AI logo

Julius AI is an AI Data Analyst that lets anyone analyze data, get insights and create visualizations within seconds.

Data and analytics
Lovable logoLovable logo

Lovable is an AI-powered development platform that helps teams build and deploy applications faster with intelligent code generation and automated workflows.

Coding tools

MagicSchool is the trusted AI platform built for K–12, used by over 6 million educators. MagicSchool helps teachers save time and reduce burnout while improving student outcomes. With curriculum-aligned tools, district-level safety, and AI literacy for students, MagicSchool empowers schools to adopt AI responsibly and effectively.

Education

Mintlify is an AI‑native documentation platform that helps teams create, maintain, and scale beautiful documentation sites built for people and LLMs. Trusted by leading startups and enterprises, Mintlify streamlines authoring with modern workflows and AI tools.

Creative content
Business intelligence

Mirage is unlocking a new era of creative possibility. The Company offers two products: Captions, for generating and editing short-form videos, and Mirage Studio, for scaling video production. Powered by Mirage's foundation models, they allow creators, teams, and brands to ship more often, with higher-quality content.

Creative content
NinjaTech AI logoNinjaTech AI logo

SuperNinja, from NinjaTech AI, is a powerful AI agent for work—with its own virtual computer, it rapidly completes complex workflows from deep research to coding.

Business intelligence

Notability provides a toolkit for note-taking with innovative study features, helping users learn their content quicker and more efficiently.

Education
Otter.ai logoOtter.ai logo

Otter.ai provides AI-powered transcription and meeting notes services, automatically converting speech to text and generating summaries for meetings and conversations.

Communications
Parcha logoParcha logo

Parcha's AI agents helps fintechs and banks carry out financial crime compliance more efficiently and accurately. Companies like Airwallex, Pipe, Flutterwave and IG user Parcha's AI agents to carry out business due diligence, reduce false positives in AML screening and verify documentary evidence in real-time.

Business intelligence
Qodo logoQodo logo

Qodo provides a unified platform for organizations to deploy and govern custom agents across the entire SDLC, from initial coding to advanced, agentic code review.

Coding tools
Replit logoReplit logo

With Replit, anyone—technical or non-technical—can build and deploy fully-functional, full-stack apps directly from their browser, without any installation, setup, or configuration.

Coding tools

Rork enables users to build a real mobile app using plain English, publish to the App Store in three clicks, and start a business.

Coding tools
Semgrep logoSemgrep logo

Semgrep Assistant provides recommendations to review, triage, and remediate security findings. Its Autotriage reduces backlogs up to 60% by eliminating false positives, and suggests which findings can be deferred or ignored. Assistant’s remediation guidance helps security teams scale by giving developers code suggestions to fix issues, right in their workflow.

Coding tools
Cybersecurity
Snowflake logoSnowflake logo

Snowflake powers the end-to-end data lifecycle - from ingesting and processing data to analyzing and modeling it, to building and sharing data and AI applications - helping engineers, analysts and leaders innovate faster and achieve more with their data.

Data and analytics
Snyk logoSnyk logo

Snyk’s AI Trust Platform helps manage and enhance enterprise security by providing an AI Bill of Materials (AI BoM) for visibility into models embedded in software. It also helps measure and mitigate novel risks like model jailbreaking through its AI model risk registry and strategic partnerships.

Coding tools
Cybersecurity
Socket logoSocket logo

Socket's malicious package detection combines LLM-based code analysis with human expertise from our internal research team. This hybrid approach leverages automated AI analysis at scale alongside expert investigation, aided by LLM-powered tools, to identify malicious code and typosquatted packages, delivering continuous monitoring of open-source software packages.

Coding tools
Cybersecurity

Solve Intelligence is the leading AI patent solution for IP teams and legal professionals globally. Over 400 IP teams across 6 continents use Solve Intelligence’s AI patent software for patent application drafting, prosecution, claim charts, and invention harvesting. Our AI assistant puts patent attorneys in the driving seat — generating first drafts of applications, crafting office action responses, analyzing prior art, and streamlining invention capture.

Communications

Sonar’s platform, SonarQube, provides AI code verification, helping developers automatically detect and fix quality, reliability, and security issues. Claude powers Sonar’s AI features across CI, IDEs, and AI agents. Sonar's solutions guide agentic development, verify agentic output, and solve identified issues via automated remediation.

Cybersecurity
Coding tools

Strider’s AI-driven Strategic Intelligence Platform fuses proprietary and customer data to deliver unmatched insights on nation-state risks and competitive threats across an organizations ecosystem. By accelerating detection and response, the platform enables corporations and governments to outpace adversaries, mitigate risks, and protect critical technologies and assets.

Cybersecurity
StudyFetch logoStudyFetch logo

StudyFetch is an AI-powered learning platform that helps students create interactive study materials, flashcards, and quizzes from their course content.

Education
Synack LogoSynack logo

Sara (Synack Autonomous Red Agent) enhances Synack’s Penetration Testing as a Service (PTaaS) platform by fusing autonomous AI capabilities with human-in-the-loop analysis, to deliver proactive, risk-based security validation.

Cybersecurity

Tabnine is an enterprise software company building AI infrastructure for modern development teams. Its platform embeds trusted, context-aware AI directly into the software development lifecycle, giving organizations the control, security, and governance required to run AI at scale in production environments.

Coding tools
Trail of Bits logoTrail of Bits logo

Trail of Bits uses Claude to enhance program analysis for security and vulnerability research in source code. We develop custom tools targeting specific vulnerabilities and improve traditional security tools like fuzzing, rules-based analysis, and secure software configurations. Claude is ideal for rapid prototyping and exploring security-related ideas.

Cybersecurity
Data and analytics
Coding tools
Triple Whale logoTriple Whale logo

Triple Whale is the agent-powered intelligence platform for faster, more confident decisions across your business.

Business intelligence

Uptycs delivers a Claude-powered AI security assistant that transforms security operations. By unifying CNAPP and XDR through a centralized security data lake, the intelligent platform enables natural conversation-driven investigations. Security teams detect threats faster, investigate deeper, and respond confidently—transforming hours of manual analysis into minutes.

Cybersecurity
Data and analytics
Vanta logoVanta logo

Vanta integrates with Claude via the Model Context Protocol to provide a natural language interface for compliance data. Users can query audits, controls, and evidence directly, automate reporting, and accelerate audits—making trust management faster, more transparent, and accessible to both technical and non-technical stakeholders.

Cybersecurity